# Enterprise-Managed Authorization
Source: https://modelcontextprotocol.io/extensions/auth/enterprise-managed-authorization

Centralized access control for MCP in enterprise environments via identity providers

The Enterprise-Managed Authorization extension (`io.modelcontextprotocol/enterprise-managed-authorization`) enables organizations to control MCP server access centrally through their existing identity provider (IdP). Instead of each employee authorizing each MCP server individually, the organization's IT or security team manages access policies in one place.

> [card] [Specification](https://github.com/modelcontextprotocol/ext-auth/blob/main/specification/stable/enterprise-managed-authorization/2026-07-28/enterprise-managed-authorization.mdx)
>
> Full technical specification for the Enterprise-Managed Authorization
> extension.

## What it is

In a standard MCP deployment, each user independently authorizes an MCP client to access each MCP server. For consumer applications, this user-driven model is ideal — it gives individuals control over what accesses their data.

In enterprise environments, this model creates friction and security gaps:

* Employees shouldn't need to understand the authorization details of every MCP server their organization uses
* Security teams can't enforce consistent access policies if each user authorizes independently
* Onboarding new employees requires them to manually authorize dozens of services
* Offboarding requires revoking access across every service individually

Enterprise-Managed Authorization solves this by introducing the organization's IdP as the authoritative decision-maker. The IdP controls which MCP servers employees can access, and under what conditions. Employees authenticate with their corporate identity — the same credentials they use for email, Slack, and other work tools — and the IdP grants or denies MCP server access based on organizational policy.

## When to use it

Use Enterprise-Managed Authorization when:

* **Deploying MCP in a corporate environment** where IT manages access to all business applications
* **Enforcing organizational access policies** — you need to ensure only authorized employees access specific MCP servers
* **Centralizing access control** — you want to add or revoke access to MCP servers from a single admin console
* **Meeting compliance requirements** — your organization needs an auditable authorization trail for all MCP server access
* **Simplifying employee experience** — employees should access MCP tools with their existing corporate SSO credentials, without per-service authorization flows

## How it works

The extension establishes a delegated authorization flow where the enterprise IdP acts as an intermediary between the MCP client and the MCP server. The MCP Client requests a special type of token from the enterprise IdP called an Identity Assertion JWT Authorization Grant, or ID-JAG. The MCP Client then exchanges the ID-JAG for an access token from the MCP server's Authorization Server:

```mermaid theme={null}
sequenceDiagram
    participant UA as Browser
    participant C as MCP Client
    participant IdP as Enterprise IdP
    participant MAS as MCP Authorization Server
    participant MRS as MCP Resource Server

    C-->>UA: Redirect to IdP
    UA->>IdP: Redirect to IdP
    Note over IdP: User Logs In
    IdP-->>UA: IdP Authorization Code
    UA->>C: IdP Authorization Code
    C->>IdP: Token Request with IdP Authorization Code
    IdP-->>C: ID Token

    note over C: User is logged<br/>in to MCP Client.<br/>Client stores ID Token.

    C->>IdP: Exchange ID Token for ID-JAG
    note over IdP: Evaluate Policy
    IdP-->>C: Responds with ID-JAG
    C->>MAS: Token Request with ID-JAG
    note over MAS: Validate ID-JAG
    MAS-->>C: MCP Access Token

    loop
    C->>MRS: Call MCP API with Access Token
    MRS-->>C: MCP Response with Data
    end

```

Key aspects of the flow:

1. **Centralized policy**: The enterprise IdP maintains a registry of approved MCP servers and the access policies for each. Administrators configure these in their existing identity management tools.

2. **Single sign-on**: Employees authenticate with their corporate credentials once. The IdP issues tokens that grant access to approved MCP servers without additional per-server authorization prompts.

3. **Policy enforcement**: The IdP evaluates access policies (group membership, role assignments, conditional access rules) before issuing tokens. Employees who lack authorization receive an appropriate error — the MCP client never receives a token for unauthorized servers.

4. **Centralized revocation**: When an administrator revokes an employee's access, the IdP stops issuing ID-JAGs for that employee to any MCP client. Access tokens already issued keep working until they expire or are revoked.

## Implementation guide

### For MCP clients

To support Enterprise-Managed Authorization, your client must:

1. **Declare support** in its per-request capabilities:

```jsonc theme={null}
{
  "jsonrpc": "2.0",
  "id": 1,
  "method": "...",
  "params": {
    // Other fields...
    "_meta": {
      // Other fields...
      "io.modelcontextprotocol/clientCapabilities": {
        "extensions": {
          "io.modelcontextprotocol/enterprise-managed-authorization": {},
        },
      },
    },
  },
}
```

2. **Support SSO** — users should authenticate to the MCP Client using the enterprise IdP. Save the Identity Assertion (either an OpenID ID Token or SAML assertion) issued during login for later use.

3. **Handle ID-JAGs** — request an ID-JAG from the enterprise IdP's token endpoint using the previously obtained Identity Assertion. This is a Token Exchange ([RFC 8693](https://datatracker.ietf.org/doc/html/rfc8693)) request with these parameters:

   * `requested_token_type`: `urn:ietf:params:oauth:token-type:id-jag`
   * `subject_token` and `subject_token_type`: the Identity Assertion and its type. SAML clients can instead exchange the assertion for a Refresh Token and send that.
   * `audience`: the issuer identifier of the MCP Authorization Server
   * `resource`: the resource identifier of the MCP Server. This parameter is optional. If it is included, the access token issued for the ID-JAG is audience-restricted to that MCP Server. If it is omitted, the behavior depends on the authorization server. For example, the authorization server can use a default resource or reject the request with an [`invalid_target`](https://datatracker.ietf.org/doc/html/rfc8707#section-2) error.

   Exchange this ID-JAG for an access token from the MCP Authorization Server's token endpoint, using the `urn:ietf:params:oauth:grant-type:jwt-bearer` grant. Do not redirect the user to the MCP Authorization Server's authorization endpoint.

4. **Support organization configuration** — allow administrators to configure the enterprise IdP's endpoints, typically via organization-level settings rather than per-user settings.

5. **Respect token scopes** — tokens issued by enterprise IdPs may have scope restrictions that differ from standard MCP authorization. Handle scope errors gracefully.

### For MCP servers

To support enterprise-managed authorization:

1. **Use an authorization server that accepts ID-JAGs**. See [Implementation support](#implementation-support).

2. **Integrate with IdP admin APIs** (optional) — publish your server's resource descriptor so enterprise administrators can configure access policies in their IdP admin console.

### For MCP Authorization Servers

1. **Advertise support**: add `urn:ietf:params:oauth:grant-profile:id-jag` to `authorization_grant_profiles_supported` and `urn:ietf:params:oauth:grant-type:jwt-bearer` to `grant_types_supported` in your metadata.

2. **Validate ID-JAGs** issued by the enterprise IdP. This typically means validating JWT signatures against the IdP's JWKS endpoint and checking the token's audience, issuer, and expiration.

3. **Map IdP claims to permissions** — ID-JAG tokens carry claims (scope and resource information) that your server uses to determine who the employee is and what the employee can access. Define your authorization logic based on these claims.

4. **Handle Account Linking** - ID-JAG tokens will always contain a subject claim and may additionally contain an email claim that can be used to link the enterprise identity to an existing account in your system. Use the subject claim as the primary stable identifier for the user, and fall back to the email claim for matching against pre-existing accounts that were created before enterprise-managed authorization was configured.

## Client support

> [!NOTE]
>
> Support for this extension varies by client. Extensions are opt-in and never active by default.

Check the [client matrix](/extensions/client-matrix) for current implementation status across MCP clients. Enterprise-Managed Authorization typically requires client-level support from the organization's IT team in addition to the MCP client application.

## Implementation support

> [!NOTE]
>
> This list is not comprehensive. It records documented support only, so a missing product or an empty cell does not mean that a role is unsupported.

Two products take part in the flow besides the MCP client: the enterprise IdP that issues the
ID-JAG, and the MCP server's authorization server that accepts it and returns an access token. One
product can fill both roles. The table lists products with public documentation for at least one
role and uses the vendor's own release label: **Available** (in a production release with no
pre-release label), **Early access** (gated by plan, environment, or request), and **Experimental**
(the vendor's pre-release label).

The IETF OAuth working group defines ID-JAG in
[draft-ietf-oauth-identity-assertion-authz-grant](https://datatracker.ietf.org/doc/draft-ietf-oauth-identity-assertion-authz-grant/).
Implementations track different draft revisions, so check each vendor's documentation for the
revision it targets.

| Product | Issues ID-JAGs | Accepts ID-JAGs | Notes |
| - | - | - | - |
| [Athenz](https://github.com/AthenZ/athenz/blob/master/docs/zts_token_exchange_requirements.md) | Available | Available | Open source. ZTS issues ID-JAGs through token exchange and accepts them through the JWT bearer grant. |
| [Auth0](https://auth0.com/docs/ai-agents-mcp/cross-app-access) | | Early access | Cross App Access for Resource Apps, early access on Enterprise, B2B Pro, and B2B Essential plans. Auth0 validates ID-JAGs from an external OIDC or SAML enterprise connection. |
| [AuthPlane](https://github.com/authplane/authserver/blob/main/docs/guides/federation/enterprise-managed-auth-xaa.md) | | Available | Self-hosted authorization server for MCP. Accepts ID-JAGs through the JWT bearer grant, enabled by default since v0.2.0. |
| [Descope](https://docs.descope.com/agentic-identity-hub/enterprise-managed-authorization/validate-id-jags) | Available | Available | Agentic Identity Hub [issues ID-JAGs](https://docs.descope.com/agentic-identity-hub/enterprise-managed-authorization/issue-id-jags) for agents through token exchange. As the MCP server's authorization server, Descope validates ID-JAGs against per-tenant trusted issuers and returns Descope access tokens. |
| [Janssen Project](https://docs.jans.io/stable/janssen-server/auth-server/endpoints/identity-assertion-authz-grant/) | Available | Available | Since 2.2.0, off by default behind the `identity_assertion_authz_grant` feature flag, targeting draft revision 04. |
| [Keycloak](https://www.keycloak.org/securing-apps/identity-assertion-jwt-authorization-grant) | | Experimental | Accepting role since 26.7.0 behind the `identity-assertion-jwt` feature flag. The guide targets draft revision 01. |
| [Okta](https://developer.okta.com/docs/concepts/xaa/) | Available | Available | Cross App Access (XAA). [Issuing](https://developer.okta.com/docs/guides/xaa-agent-to-app/main/) is included in Okta SSO for Identity Engine orgs, capped at 250 ID-JAGs per user per resource app per month. Higher volume requires Okta for AI Agents. [Custom authorization servers](https://developer.okta.com/docs/guides/ai-agent-token-exchange/authserver/main/) accept Okta-issued ID-JAGs through the JWT bearer grant with Okta for AI Agents. |
| [Ping Identity](https://docs.pingidentity.com/pingfederate/13.1/release_notes/pf_release_notes_131.html#identity-assertion-jwt-authorization-grant-id-jag) | Available | Available | PingFederate 13.1 and later. Issues ID-JAGs through token exchange on an SP connection and [accepts them](https://docs.pingidentity.com/pingfederate/13.1/administrators_reference_guide/pf_configuring_oauth_assertion_grant_idp_connection.html) on an OAuth assertion grant IdP connection. |
| [Scalekit](https://docs.scalekit.com/mcp/auth-methods/xaa/) | | Early access | Enterprise plan. Scalekit enables XAA per workspace on request. |
| [Stytch](https://stytch.com/docs/connected-apps/guides/cross-app-access) | | Available | Connected Apps in B2B projects exchange an ID-JAG from an external workforce IdP for a Stytch access token through the JWT bearer grant. |
| [ThunderID](https://thunderid.dev/docs/use-cases/ai-agents/mcp-authorization/enterprise-managed-authorization/) | Available | Available | Open-source IAM project of LF Decentralized Trust, 1.0 and later. Ships a dedicated Enterprise-Managed Authorization guide covering both roles. |
| [WorkOS AuthKit](https://workos.com/docs/authkit/mcp#cross-app-access) | | Early access | WorkOS enables Cross App Access per environment on request, with no server code changes needed after that. Not supported with Standalone MCP Auth. |

Server frameworks that accept ID-JAGs include Cloudflare's
[`workers-oauth-provider`](https://github.com/cloudflare/workers-oauth-provider) (experimental
`enterpriseManagedAuthorization` option since 0.7.0) and
[FastMCP](https://gofastmcp.com/servers/auth/oauth-proxy#identity-assertion-sep-990) 4.0 and later
(beta). The [Cross-App Access directory on oauth.net](https://oauth.net/cross-app-access/)
is a community list that also covers requesting applications. For MCP client support, see the
[client matrix](/extensions/client-matrix).

## Related resources

> [card] [ext-auth repository](https://github.com/modelcontextprotocol/ext-auth)
>
> Source code and reference implementations

> [card] [Full specification](https://github.com/modelcontextprotocol/ext-auth/blob/main/specification/stable/enterprise-managed-authorization/2026-07-28/enterprise-managed-authorization.mdx)
>
> Technical specification with normative requirements

> [card] [SEP-990](/seps/990-enable-enterprise-idp-policy-controls-during-mcp-o)
>
> Original proposal: Enable Enterprise IdP Policy Controls

> [card] [MCP Authorization](/specification/latest/basic/authorization)
>
> Core MCP authorization specification