# OAuth Client Credentials
Source: https://modelcontextprotocol.io/extensions/auth/oauth-client-credentials

Machine-to-machine authentication for MCP using the OAuth 2.0 client credentials flow

The OAuth Client Credentials extension (`io.modelcontextprotocol/oauth-client-credentials`) adds support for the [OAuth 2.0 client credentials flow](https://datatracker.ietf.org/doc/html/rfc6749#section-4.4) to MCP. This enables automated systems to connect to MCP servers without interactive user authorization.

> [card] [Specification](https://github.com/modelcontextprotocol/ext-auth/blob/main/specification/stable/oauth-client-credentials/2026-07-28/oauth-client-credentials.mdx)
>
> Full technical specification for the OAuth Client Credentials extension.

## What it is

The standard MCP authorization flow requires a user to interactively approve access — a browser opens, the user logs in, and grants permission. That works well for humans, but breaks down when there's no user present.

The OAuth Client Credentials extension solves this by letting a client authenticate using application-level credentials (a client ID and secret, or a signed JWT assertion) rather than delegated user credentials. The client proves its identity directly to the authorization server, which issues an access token without requiring a browser redirect or user interaction.

## When to use it

Use OAuth Client Credentials when:

* **Background services** need to call MCP tools on a schedule or in response to events, without a user present
* **CI/CD pipelines** invoke MCP servers as part of automated build, test, or deployment workflows
* **Server-to-server integrations** connect two backend systems where there's no end user involved
* **Daemon processes** or long-running workers need persistent access to MCP resources

If your integration has a human user who should explicitly authorize access, use the standard MCP authorization flow instead.

## How it works

The extension supports two credential formats:

### JWT Bearer Assertions (recommended)

Defined in [RFC 7523](https://datatracker.ietf.org/doc/html/rfc7523), JWT Bearer Assertions let the client sign a token with its private key and present it as proof of identity. The authorization server validates the signature using the client's registered public key.

```mermaid theme={null}
sequenceDiagram
    participant Client
    participant AS as Authorization Server
    participant MCP as MCP Server

    Client->>AS: POST /token<br/>grant_type=client_credentials<br/>client_assertion_type=urn:ietf:params:<br/>oauth:client-assertion-type:jwt-bearer<br/>client_assertion=<signed JWT><br/>resource=<MCP server URI>
    AS-->>Client: access_token
    Client->>MCP: MCP request (Bearer token)
```

The JWT assertion typically includes:

* `iss`: Client ID (the issuer)
* `sub`: Client ID (subject being authenticated)
* `aud`: Authorization server issuer identifier (the `issuer` value from its metadata), as the only value. [RFC 10070](https://www.rfc-editor.org/rfc/rfc10070.html) disallows the token endpoint URL, which RFC 7523 permitted
* `exp`: Expiration time
* `iat`: Issued-at time

### Client Secrets

For simpler deployments, the extension also supports the standard client credentials flow using a `client_id` and `client_secret`. The client sends its credentials directly to the authorization server's token endpoint and receives an access token in return.

```mermaid theme={null}
sequenceDiagram
    participant Client
    participant AS as Authorization Server
    participant MCP as MCP Server

    Client->>AS: POST /token<br/>grant_type=client_credentials<br/>client_id + client_secret<br/>resource=<MCP server URI>
    AS-->>Client: access_token
    Client->>MCP: MCP request (Bearer token)
```

> [!WARNING]
>
> Client secrets are **long-lived credentials** that grant access without user interaction. If a secret is leaked, an attacker can silently authenticate as your application until the secret is rotated. To reduce risk:
>
> * Store secrets in a secrets manager, never in source code or environment files checked into version control.
> * Rotate secrets on a regular schedule and immediately after any suspected compromise.
> * Scope credentials to the minimum permissions required.
> * Prefer JWT assertions when possible — they are short-lived and do not require transmitting the signing key.

## Implementation guide

### For MCP clients

To use the OAuth Client Credentials extension, your client must:

**1. Declare support**

Include the extension in its per-request capabilities:

```jsonc theme={null}
{
  "jsonrpc": "2.0",
  "id": 1,
  "method": "...",
  "params": {
    // Other fields...
    "_meta": {
      // Other fields...
      "io.modelcontextprotocol/clientCapabilities": {
        "extensions": {
          "io.modelcontextprotocol/oauth-client-credentials": {},
        },
      },
    },
  },
}
```

**2. Obtain an access token**

Request a token from the authorization server using the client credentials grant before connecting to the MCP server.

**3. Include the token**

Pass the token in the `Authorization` header of HTTP requests to the MCP server:

```
Authorization: Bearer <access_token>
```

**4. Handle token refresh**

Client credentials tokens typically have shorter lifetimes than user-delegated tokens. Implement token refresh logic to obtain a new token before expiry.

### For MCP servers

To accept client credentials tokens, your server must:

**1. Validate the token**

On each request, validate the access token and its audience as described in [Token Handling](/specification/latest/basic/authorization#token-handling).

**2. Check scopes**

Ensure the token includes the required scopes for the requested operation.

**3. Advertise support**

Optionally (but recommended for discoverability), include the extension in the `server/discover` response:

```jsonc theme={null}
{
  "jsonrpc": "2.0",
  "id": 1,
  "result": {
    // Other fields...
    "capabilities": {
      "extensions": {
        "io.modelcontextprotocol/oauth-client-credentials": {},
      },
    },
  },
}
```

## SDK examples

The official MCP SDKs provide built-in support for client credentials authentication. Both handle token acquisition and refresh automatically.

**1. Install the SDK**

> [tab] TypeScript
>
> ```bash theme={null}
> npm install @modelcontextprotocol/client
> ```

> [tab] Python
>
> ```bash theme={null}
> pip install mcp
> ```

**2. Create a provider and connect**

Each sample pins the issuer of the authorization server that provisioned the credentials, so the client refuses to send them to any other authorization server the MCP server might advertise.

Choose the credential format that matches your setup:

#### Using a client secret

> [tab] TypeScript
>
> ```typescript theme={null}
> import {
>   Client,
>   ClientCredentialsProvider,
>   StreamableHTTPClientTransport,
> } from "@modelcontextprotocol/client";
>
> const provider = new ClientCredentialsProvider({
>   clientId: "my-service",
>   clientSecret: "s3cr3t",
>   expectedIssuer: "https://auth.example.com",
> });
>
> const client = new Client(
>   { name: "my-service", version: "1.0.0" },
>   { capabilities: {} },
> );
>
> const transport = new StreamableHTTPClientTransport(
>   new URL("https://mcp.example.com/mcp"),
>   { authProvider: provider },
> );
>
> await client.connect(transport);
>
> // Use the client
> const tools = await client.listTools();
> console.log(
>   "Available tools:",
>   tools.tools.map((t) => t.name),
> );
>
> await transport.close();
> ```

> [tab] Python
>
> ```python theme={null}
> import asyncio
>
> import httpx2
>
> from mcp import Client
> from mcp.client.auth.extensions.client_credentials import (
>     ClientCredentialsOAuthProvider,
> )
> from mcp.client.streamable_http import streamable_http_client
> from mcp.shared.auth import OAuthClientInformationFull, OAuthToken
>
>
> class InMemoryTokenStorage:
>     def __init__(self) -> None:
>         self.tokens: OAuthToken | None = None
>         self.client_info: OAuthClientInformationFull | None = None
>
>     async def get_tokens(self) -> OAuthToken | None:
>         return self.tokens
>
>     async def set_tokens(self, tokens: OAuthToken) -> None:
>         self.tokens = tokens
>
>     async def get_client_info(self) -> OAuthClientInformationFull | None:
>         return self.client_info
>
>     async def set_client_info(self, client_info: OAuthClientInformationFull) -> None:
>         self.client_info = client_info
>
>
> provider = ClientCredentialsOAuthProvider(
>     server_url="https://mcp.example.com/mcp",
>     storage=InMemoryTokenStorage(),
>     client_id="my-service",
>     client_secret="s3cr3t",
>     scope="read write",
>     issuer="https://auth.example.com",
> )
>
>
> async def main() -> None:
>     async with httpx2.AsyncClient(auth=provider) as http_client:
>         transport = streamable_http_client(
>             "https://mcp.example.com/mcp",
>             http_client=http_client,
>         )
>         async with Client(transport) as client:
>             # Use the client
>             tools = await client.list_tools()
>             print("Available tools:", [t.name for t in tools.tools])
>
>
> if __name__ == "__main__":
>     asyncio.run(main())
> ```

#### Using a JWT private key

> [tab] TypeScript
>
> ```typescript theme={null}
> import {
>   Client,
>   PrivateKeyJwtProvider,
>   StreamableHTTPClientTransport,
> } from "@modelcontextprotocol/client";
>
> const provider = new PrivateKeyJwtProvider({
>   clientId: "my-service",
>   privateKey: process.env.CLIENT_PRIVATE_KEY_PEM,
>   algorithm: "RS256",
>   expectedIssuer: "https://auth.example.com",
> });
>
> const client = new Client(
>   { name: "my-service", version: "1.0.0" },
>   { capabilities: {} },
> );
>
> const transport = new StreamableHTTPClientTransport(
>   new URL("https://mcp.example.com/mcp"),
>   { authProvider: provider },
> );
>
> await client.connect(transport);
>
> // Use the client
> const tools = await client.listTools();
> console.log(
>   "Available tools:",
>   tools.tools.map((t) => t.name),
> );
>
> await transport.close();
> ```

> [tab] Python
>
> ```python theme={null}
> import asyncio
> from pathlib import Path
>
> import httpx2
>
> from mcp import Client
> from mcp.client.auth.extensions.client_credentials import (
>     PrivateKeyJWTOAuthProvider,
>     SignedJWTParameters,
> )
> from mcp.client.streamable_http import streamable_http_client
> from mcp.shared.auth import OAuthClientInformationFull, OAuthToken
>
>
> class InMemoryTokenStorage:
>     def __init__(self) -> None:
>         self.tokens: OAuthToken | None = None
>         self.client_info: OAuthClientInformationFull | None = None
>
>     async def get_tokens(self) -> OAuthToken | None:
>         return self.tokens
>
>     async def set_tokens(self, tokens: OAuthToken) -> None:
>         self.tokens = tokens
>
>     async def get_client_info(self) -> OAuthClientInformationFull | None:
>         return self.client_info
>
>     async def set_client_info(self, client_info: OAuthClientInformationFull) -> None:
>         self.client_info = client_info
>
>
> # Create a signed JWT assertion provider from key parameters
> jwt_params = SignedJWTParameters(
>     issuer="my-service",
>     subject="my-service",
>     signing_key=Path("private_key.pem").read_text(),
>     signing_algorithm="RS256",
>     lifetime_seconds=300,
> )
>
> provider = PrivateKeyJWTOAuthProvider(
>     server_url="https://mcp.example.com/mcp",
>     storage=InMemoryTokenStorage(),
>     client_id="my-service",
>     assertion_provider=jwt_params.create_assertion_provider(),
>     scope="read write",
>     issuer="https://auth.example.com",
> )
>
>
> async def main() -> None:
>     async with httpx2.AsyncClient(auth=provider) as http_client:
>         transport = streamable_http_client(
>             "https://mcp.example.com/mcp",
>             http_client=http_client,
>         )
>         async with Client(transport) as client:
>             # Use the client
>             tools = await client.list_tools()
>             print("Available tools:", [t.name for t in tools.tools])
>
>
> if __name__ == "__main__":
>     asyncio.run(main())
> ```

## Client support

> [!NOTE]
>
> Support for this extension varies by client. Extensions are opt-in and never active by default.

Check the [client matrix](/extensions/client-matrix) for current implementation status across MCP clients.

## Related resources

> [card] [ext-auth repository](https://github.com/modelcontextprotocol/ext-auth)
>
> Source code and reference implementations

> [card] [Full specification](https://github.com/modelcontextprotocol/ext-auth/blob/main/specification/stable/oauth-client-credentials/2026-07-28/oauth-client-credentials.mdx)
>
> Technical specification with normative requirements

> [card] [RFC 6749 — Client Credentials Grant](https://datatracker.ietf.org/doc/html/rfc6749#section-4.4)
>
> The underlying OAuth 2.0 specification

> [card] [RFC 7523 — JWT Bearer Assertions](https://datatracker.ietf.org/doc/html/rfc7523)
>
> JWT assertion format specification