# Authorization Extensions
Source: https://modelcontextprotocol.io/extensions/auth/overview

Supplementary authorization mechanisms for the Model Context Protocol

The [ext-auth repository](https://github.com/modelcontextprotocol/ext-auth) contains official MCP extensions that add authorization capabilities beyond the core MCP specification. These extensions address specific real-world scenarios where the standard OAuth 2.0 authorization code flow isn't the right fit.

> [card] [modelcontextprotocol/ext-auth](https://github.com/modelcontextprotocol/ext-auth)
>
> Source code, specifications, and reference implementations for MCP
> authorization extensions.

## Why authorization extensions?

The core MCP specification includes a robust [authorization framework](/specification/latest/basic/authorization) built on OAuth 2.0. That framework handles the common case well: a user interactively grants an MCP client permission to access a server on their behalf.

But not every MCP deployment fits this pattern:

* **Machine-to-machine integrations** don't have a human in the loop. Background services, CI pipelines, and automated workflows need to authenticate without interactive user consent flows.
* **Enterprise environments** often have centralized identity providers (IdPs) that enforce policy across all applications. Requiring employees to authorize each MCP server individually creates friction and bypasses existing security controls.

The ext-auth extensions address these gaps.

## Available extensions

> [card] [OAuth Client Credentials](/extensions/auth/oauth-client-credentials)
>
> Machine-to-machine authentication using the OAuth 2.0 client credentials
> flow. No user interaction required.

> [card] [Enterprise-Managed Authorization](/extensions/auth/enterprise-managed-authorization)
>
> Centralized access control via enterprise identity providers. Employees
> access MCP servers through their organization's IdP.

## Choosing the right extension

| Scenario | Recommended extension |
| - | - |
| Background service or daemon accessing an MCP server | [OAuth Client Credentials](/extensions/auth/oauth-client-credentials) |
| CI/CD pipeline calling MCP tools | [OAuth Client Credentials](/extensions/auth/oauth-client-credentials) |
| Server-to-server API integration | [OAuth Client Credentials](/extensions/auth/oauth-client-credentials) |
| Enterprise employees accessing MCP servers at work | [Enterprise-Managed Authorization](/extensions/auth/enterprise-managed-authorization) |
| Organization-wide MCP access policy enforcement | [Enterprise-Managed Authorization](/extensions/auth/enterprise-managed-authorization) |
| Standard interactive user authorization | Core MCP spec (no extension needed) |

## Client support

Authorization extension support varies by client. See the [client matrix](/extensions/client-matrix) for a full breakdown. Both extensions require explicit support from the MCP client — they are never active by default.

## Specification

Both extensions are specified in the [ext-auth repository](https://github.com/modelcontextprotocol/ext-auth/tree/main/specification/stable). They use the standard MCP [extension negotiation](/extensions/overview#negotiation) mechanism: clients declare support in the `extensions` field of the `io.modelcontextprotocol/clientCapabilities` they send in each request's `_meta`, and servers advertise theirs in the capabilities returned by [`server/discover`](/specification/draft/server/discover).